Chapter 03

Common architecture patterns

Chapter 03
52 min remaining

These use cases demonstrate significant agent potential across industries, but successful implementation also depends entirely on choosing the right models, technologies, and an architectural approach. A customer support agent handling routine queries needs a fundamentally different design than a multi-domain research system analyzing complex datasets.

Understanding these architectural patterns helps you match technical complexity to business requirements while avoiding over-engineering that increases costs without delivering proportional value.

Let's begin with the foundational design principles that guide successful AI agent implementations.

Agent design best practices

Start simple, scale intelligently. As discussed in Building Effective AI Agents (opens in new tab), we suggest teams begin with single-purpose agents that do one thing well, then gradually develop them into more sophisticated systems as your requirements evolve. Simple systems are cheaper to run (fewer tokens, less compute), easier to debug when things go wrong, and give you clear metrics that actually tie to business outcomes.

Choose the right model for the job. There are a lot of AI models out there with a lot of different abilities and choosing the right one is critical.

The key is balancing three factors: capabilities, speed, and cost. Think of it like choosing the right tool from a toolbox: you wouldn't use a sledgehammer to hang a picture frame, and you wouldn't use a tack hammer to demolish a wall. For instance, if you're building multi-agent coding frameworks or doing complex financial analysis, you'll want the most capable model available (opens in new tab). But if you're processing thousands of straightforward customer support tickets or extracting data from forms, a lighter, faster model will get the job done just as well at a fraction of the cost.

The performance spectrum ranges from models optimized for the most complex reasoning tasks down to models designed for high-volume, straightforward applications. This means you can match your specific use case to the appropriate level of capability. Running a simple task through a premium model isn't just wasteful, it's also slower and more expensive at scale. When you're processing hundreds or thousands of requests, those differences compound quickly.

Practice modular design. This space moves quickly; new capabilities and features emerge regularly. Design your systems for modularity so you can evolve your agent's capabilities without needing to radically redesign your infrastructure. Your architecture should bend with progress, not break under it.

  • Agent modularity, for example, might leverage a composition pattern where:
  • Prompts are defined in centralized configuration files or libraries
  • Tools as discrete reusable modules

Agents are defined as needed, leveraging only the tools and/or resources needed to accomplish their assigned task.

This composition pattern might have separate modules for web search, database queries, and email composition, along with prompt templates for different reasoning styles (analytical, creative, technical) or for different roles. Following it lets you quickly define necessary agents during development and select predefined resources as needed.

Modular agents like these can scale organically, particularly those built on frameworks like LangGraph or Mastra. As new AI capabilities emerge, a componentized agent architecture offers natural integration points without system-wide refactoring. You can easily integrate new tools into modular agent frameworks, and update the central configuration to roll out enhanced prompting techniques across all agents.

Extend capabilities with Agent Skills. Agent Skills (opens in new tab) provide a structured way to equip your agents with specialized knowledge, workflows, and tool integrations beyond their base capabilities. Rather than encoding all domain expertise directly in prompts, Skills act as modular capability packages that agents can leverage when needed.

Composable architecture: Skills can work together on complex tasks and invoke other skills as needed. This enables sophisticated workflows—for example, a compliance skill might call a document analysis skill, which in turn uses a specialized extraction skill. This composability lets you build hierarchies of capability without creating monolithic implementations.

When to use Skills

  • Domain-specific expertise (financial analysis, legal review, scientific research)
  • Standardized workflows your organization has refined
  • Specialized tool integrations (databases, APIs, internal systems)
  • Industry-specific best practices and compliance requirements

Implementation approach: Skills integrate seamlessly with both single-agent and multi-agent architectures. In single-agent systems, Skills extend the agent's baseline capabilities. In multi-agent systems, different agents can configure different skills based on their specialization—a financial analysis agent might use risk assessment skills while a customer support agent uses CRM integration skills.

This modular approach means you can update skills independently without rewriting agent logic, share Skills across multiple Agents, and scale capabilities as your organization's needs evolve.

Build observable systems that explain themselves. AI applications often function like black boxes, and agents add additional layers of complexity. Beyond standard practices like structured logging, centralized monitoring, and distributed tracing, AI applications introduce unique observability challenges that traditional application performance monitoring tools weren't designed to handle.

The core issue is that AI systems are non-deterministic with opaque reasoning processes. When an AI agent fails or behaves unexpectedly, you can't simply examine a stack trace—you need visibility into prompt chains, model decision paths, retrieval contexts, token consumption, and the entire reasoning workflow. Traditional debugging often falls short when the core logic happens inside a neural network.

The key insight is that debugging AI applications requires understanding not just what happened, but why the model made specific decisions and how context flowed through multi-step reasoning chains.

With these foundational principles established, let's examine how they apply to specific architectural patterns. We'll start with the simplest approach that works for the majority of enterprise use cases, then progress to more sophisticated patterns that justify their complexity through measurable performance gains.

Single-agent systems

In a single-agent system, an AI-powered agent operates in a continuous loop: perceive the environment, decide next steps, and act to accomplish a goal.

Typically, interacting with an agent follows this pattern:

  1. A user gives the agent a task.
  2. The agent then formulates a plan, executes actions based on available tools, observes the results, and adjusts its approach based on feedback.
  3. The agent keeps repeating this cycle until the task is completed or it hits a stopping condition like "pause here for human review."

Architecture overview: The core components of a single-agent system include: an AI model that serves as the reasoning engine, a prompt that defines the agent's role and capabilities, and a toolkit of integrations that enable the agent to interact with external systems and perform specific functions. Skills also provide an additional layer of capability, equipping agents with specialized domain knowledge, workflows, and best practices that extend beyond their base training, enabling a single agent to handle complex tasks that might otherwise require multiple specialized agents.

When to use: Single agents excel when tackling open-ended problems where the path forward isn't clear from the start. You can't predetermine the solution because you don't know how many steps will be required or what obstacles will emerge along the way.

When to avoid: When you need to get the perfect answer on the first try, 100% of the time. A single agent is a powerful resource, but to handle complex problems, or to achieve the highest level of accuracy you will want to leverage multi-agent architecture. However, before scaling to multi-agent systems, consider whether adding specialized skills to your single agent might achieve your accuracy requirements more efficiently.

Example: Single-agent research agent

You deploy a research agent configured with the Model Context Protocol (MCP) (opens in new tab) to connect the agent to your various systems, including content repositories, business tools, and development environments. The diagram below shows how your single agent can handle a relatively complex task leveraging multiple tools.

1. User query: An employee passes the following user query to the research agent: "Research remote work productivity tools that engineering teams are adopting and see if any correlate with our internal productivity metrics"

2. Initial analysis: Claude assesses the user query:

  • Think: "This query requires two distinct data sources: external research on productivity tools and internal company metrics. I should decompose this into parallel searches since the external research doesn't depend on internal data initially. I'll need to correlate findings at the end."

3. Skills in action: This research agent leverages specialized skills, including:

  • Research methodology skills that guide systematic literature review approaches
  • Data correlation skills that provide frameworks for identifying meaningful patterns
  • Business intelligence skills that ensure insights align with organizational priorities

these Skills enable the agent to apply proven frameworks rather than reasoning from first principles, improving both accuracy and efficiency.

4. Task decomposition and planning: Based on the thinking analysis, Claude plans its approach:

  • External web search for productivity tool adoption trends
  • Internal database queries for company productivity metrics
  • Parallel tool execution for optimal efficiency
  • Correlation methodology for synthesis

5. Parallel tool execution: Claude leverages its native parallel tool calling capability to execute multiple tools simultaneously:

  • Web search tool (via MCP): Searches for remote work productivity tools and adoption data
  • SQL database tool (via MCP): Queries internal productivity metrics across teams and time periods

Both tools execute concurrently, reducing total response time significantly.

6. Iterative analysis and refinement: After processing initial results, Claude uses the think tool for deeper analysis:

  • Think: "Web search returned comprehensive tool categories and general adoption trends, but need more specific data on engineering team preferences. Database query successful—have baseline productivity metrics. Need refined search for quantitative adoption data and team-specific feedback."

Claude executes follow-up queries based on this analysis:

  • Web search tool: Refined search targeting engineering-specific adoption patterns
  • SQL database tool: Targeted queries correlating tool implementation periods with productivity changes

7. Data synthesis and correlation: Using the think tool for comprehensive analysis:

Think: "External research shows clear adoption trends across development tools, project management platforms, and communication systems. Internal metrics reveal productivity variations across teams and quarters. Cross-referencing implementation timelines with performance data to identify potential correlations while accounting for external factors."

8. Result generation: Claude synthesizes findings using extended context capabilities (opens in new tab) to maintain full conversation context and provides consolidated results:

"Research identified several categories of remote work productivity tools with significant engineering team adoption: development environment tools…"

Multi-agent systems

Multi-agent architectures coordinate multiple specialized agents to tackle complex problems that exceed the capabilities of a single generalist system. Rather than one AI model handling everything, tasks are decomposed, distributed, and executed across multiple agents, often with distinct expertise for specific types of queries. The results from multiple agents are then synthesized into a coherent response.

Internal Anthropic research shows that for complex tasks requiring pursuit of multiple independent directions simultaneously, multi-agent systems outperform single-agent systems by 90.2%. The key insight is that intelligence reaches a threshold where "multi-agent systems become a vital way to scale performance (opens in new tab)" because "groups of agents can accomplish far more" than individuals, much like human organizations.

Architecture overview: Multiple agents with specialized capabilities work toward common goals. This might involve orchestrators delegating to specialists or hierarchical structures where senior agents manage subagents. Communication happens directly between agents or through shared memory and message queues that coordinate their efforts. Agent Skills can also be strategically distributed across agents to create deep specialization.

When to use: Multi-agent systems excel when single agents hit fundamental limits. Choose multi-agent architectures when: (1) tasks involve open-ended problems where it's difficult to predict the required steps in advance and require the flexibility to pivot or explore tangential connections as the investigation unfolds (opens in new tab); (2) you need specialized expertise that would overwhelm a generalist agent, research shows single agents fall off sharply when there are two or more distractor domains (opens in new tab); or (3) problems demand broad-based queries that involve pursuing multiple independent directions simultaneously (opens in new tab), where parallel processing provides substantial performance gains. They're particularly effective for complex research, comprehensive analysis spanning multiple disciplines, or scenarios requiring sustained autonomous operation across diverse knowledge domains.

Implementation considerations: Multi-agent systems deliver impressive power for complex tasks, but that power comes with proportional complexity in both architecture and operational costs. Multi-agent architectures consume tokens rapidly, requiring tasks where the business value justifies the increased performance costs. Design your system to scale effort appropriately—simple queries shouldn't trigger expensive multi-agent workflows.

Observability becomes even more critical. As outlined previously, traditional debugging approaches fail because agents make dynamic decisions and are non-deterministic between runs. In a multi-agent architecture where agent decisions multiply, it's essential to implement tracing that captures not just individual agent behavior but agent decision patterns and interaction structures to diagnose root causes when coordination fails (opens in new tab). Without comprehensive observability into how agents communicate, delegate tasks, and synthesize results, debugging becomes nearly impossible when emergent behaviors arise from complex agent interactions.

When considering multi-agent implementation, start by clearly defining what you're trying to accomplish and build the simplest solution that meets your requirements. Design for modularity and scalability from the beginning; you'll appreciate this foundation when you need to add new capabilities or scale existing ones.

Architecture patterns

Multi-agent systems organize around two fundamental coordination concepts: centralized and decentralized architectures, each addressing different coordination challenges and use cases.

Centralized systems employ hierarchical patterns where a central supervisor intelligently delegates tasks to specialized agents, creating clear chains of responsibility that mirror effective human organizational structures. These hierarchical systems are known by various names such as supervisory, orchestrator, or router patterns, with each representing slightly different permutations of centralized control, while some focus primarily on task delegation, others on routing decisions, and still others on full orchestration of agent interactions.

Decentralized systems use collaborative patterns where autonomous agents communicate directly in peer-to-peer fashion, negotiate roles dynamically, and solve complex problems through distributed intelligence. Collaborative systems are sometimes termed swarm or federated architectures, reflecting their emphasis on emergent coordination rather than imposed control.

Supporting these architecture patterns are agentic workflows, which provide structured orchestration for multi-step processes, defining the sequence and conditions under which agents execute tasks across distributed environments.

The core distinction lies in their coordination philosophy: centralized control versus distributed autonomy versus structured orchestration. Organizations frequently combine these patterns to create robust, scalable solutions that match their specific business requirements.

Hierarchical/supervisory systems

Hierarchical systems use a central controller to coordinate multiple role-specific agents through intelligent task delegation. A supervisor agent analyzes incoming requests, routes them to appropriate specialists, and synthesizes responses, creating a clear chain of responsibility that scales effectively with organizational complexity.

In hierarchical systems, individual subagents (opens in new tab) are treated as tools, where a supervisor agent uses a tool-calling model to decide which agent tools to invoke. This pattern mirrors how effective human teams operate: specialists focus on their domain expertise while coordinators handle task distribution and integration. Subagents can also have their own subagents, with these groups abstracted from the supervisor agent, which only interacts with the subagent team leader and remains unaware of further delegation.

The economics favor this approach despite higher token usage. While multi-agent systems consume significantly more tokens than single interactions, the performance gains justify the cost for high-value, complex tasks that require specialized knowledge or exceed single-agent context limits.

Implementation variations differ in how they balance coordination overhead with response quality:

  • Full orchestration systems maintain complete supervisory control over user interactions and task execution
  • Routing-focused implementations specialize in delegation decisions, potentially handing off user communication to specialist agents
  • Hybrid coordination approaches selectively involve supervisors based on task complexity

Key challenge: Context management

The orchestrator agent may face the fundamental problem that context grows too complex for one agent to manage effectively (opens in new tab), creating performance bottlenecks as agents struggle to maintain coherence across extended interactions. This context complexity manifests as context window overflow, degraded reasoning performance, and coordination failures between agents.

Successful implementations need solid context management strategies: context editing (opens in new tab) automatically clears stale tool calls and results when you approach token limits while keeping conversation flow intact, and memory tools let your agents store and retrieve information outside the context window through file-based systems that persist across sessions (opens in new tab). You should also consider having your tools include pagination, range selection, filtering, and truncation with sensible defaults, capping responses at manageable sizes (something like 25,000 tokens) to prevent context exhaustion (opens in new tab).

Example: Multi-agent hierarchical workflow - Marketing campaign development

A marketing agency deploys a hierarchical multi-agent system to develop comprehensive marketing campaigns, with a supervisor agent coordinating specialist agents to ensure strategic alignment while leveraging deep domain expertise across all campaign components.

1. Campaign brief submission: A client submits a marketing campaign brief including objectives, target audience, budget constraints, timeline, and brand guidelines to the system.

2. Marketing director agent (supervisor): The supervisor agent analyzes the campaign requirements, identifies key deliverables, determines resource allocation, and creates a strategic execution plan that maps specific tasks to appropriate specialist agents.

3. Market research agent: Receives directive from supervisor to conduct target audience analysis, competitive landscape research, and market opportunity assessment, reporting findings back to the marketing director agent.

4. Creative design agent: Gets tasked by supervisor to develop visual concepts, brand assets, and design frameworks based on market research insights and brand guidelines, with the supervisor reviewing and approving creative direction.

5. Copywriting agent: Receives assignment from supervisor to create messaging strategy, ad copy, and content across all channels, ensuring consistency with creative direction and market positioning established by previous agents.

6. Media planning agent: Gets directed by supervisor to develop media mix recommendations, channel selection, budget allocation across platforms, and timing strategy based on audience insights and creative requirements.

7. Campaign integration and approval: The marketing director agent is tasked to synthesize all specialist outputs, ensures strategic coherence, resolves any conflicts between specialist recommendations, and prepares the integrated campaign proposal.

8. Submit comprehensive campaign strategy: The final integrated marketing campaign with creative assets, media plan, budget allocation, timeline, and success metrics is delivered to the client.

Collaborative systems

Collaborative systems enable multiple specialized agents to work together in real-time through sophisticated coordination mechanisms, sharing information and coordinating actions to achieve outcomes that exceed individual agent capabilities. Unlike hierarchical systems with central control, collaborative patterns emphasize peer-to-peer interaction where agents communicate directly, negotiate roles dynamically, and collectively solve complex problems through distributed intelligence.

In collaborative systems, agents operate as autonomous entities that communicate, coordinate, and collaborate through various mechanisms to achieve collective goals. This approach mirrors human teamwork where specialists contribute their expertise while maintaining awareness of the broader objective. The key differentiator is that coordination emerges from agent interactions rather than being imposed by a central authority.

Implementation variations differ in how agents coordinate and share context:

  • Group chat orchestration enables multiple agents to solve problems, make decisions, or validate work by participating in a shared conversation thread where they collaborate through discussion
  • Event-driven coordination uses events as a shared language, acting as structured updates that enable agents to interpret instructions, share context, and coordinate tasks
  • Blackboard architectures provide shared knowledge repositories where all agents can read from and write to a central knowledge repository acting as collective memory

Key challenge: Communication complexity and emergent behavior unpredictability

Collaborative systems face fundamental challenges in managing inter-agent communication and predicting system behavior. Frequent communication between agents leads to increased computational costs and complexity, while multi-agent systems have emergent behaviors that arise without specific programming, where small changes can unpredictably affect how agents behave (opens in new tab). Success requires frameworks for collaboration that define division of labor, problem-solving approaches, and effort budgets rather than strict instructions. Additional challenges include preventing agents from bouncing tasks indefinitely and implementing robust conflict resolution mechanisms.

Example: Multi-agent collaborative workflow - Competitive Intelligence Gathering

A strategic consulting firm deploys a collaborative multi-agent intelligence system where specialized analysis agents work together in real-time, cross-referencing findings and building comprehensive competitive landscapes that exceed individual agent capabilities through collective intelligence.

1. Intelligence request initiation: Client requests comprehensive competitive analysis, triggering coordinated intelligence gathering across all specialized analysis agents.

2. Coordinated data collection: The client request is placed in a queue. Pricing, product, marketing, financial, social media, and strategic intelligence agents establish communication channels and divide monitoring responsibilities to avoid duplication.

3. Cross-agent collaboration: Agents continuously share findings in real-time - pricing agents alert product agents about feature-price correlations, marketing agents share campaign data with financial agents, and social media agents provide sentiment insights to strategic agents.

4. Intelligence validation: All agents cross-reference discoveries to identify contradictions, validate findings across multiple data sources, and build corroborated competitor profiles.

5. Collective synthesis: Agents collaborate to integrate multi-dimensional insights, assess market opportunities, and develop predictive intelligence about competitor strategic moves.

6. Strategic intelligence report: The report agent develops a comprehensive competitive landscape analysis with validated findings, predictive insights, and strategic recommendations based on collective agent intelligence.

7. Submit intelligence report: The final integrated intelligence report with metrics is delivered to the client.

Agentic workflows

Agentic workflows define the structure of how agents operate, including how they communicate, hand off tasks, and collaborate toward shared objectives. Unlike the dynamic behavior of individual agents, workflows are predefined and static. The two common agent workflow patterns are sequential and hierarchical.

Sequential workflows

Sequential workflows use predetermined control flow with defined execution paths, ensuring predictable agent transitions that are ideal for repeatable processes like document approval chains or compliance checks. These workflows provide clear audit trails and deterministic behavior, making them well-suited for regulatory environments where process consistency and traceability are critical.

Sequential workflows can leverage either software-defined decision points, such as conditional logic based on task outcomes or system state changes, or AI-driven routing where models decide application control flow based on intermediate results and contextual factors. This hybrid approach allows for both the reliability of predetermined paths and the flexibility to adapt based on content analysis or dynamic conditions.

The key advantage is operational predictability, you can map out the entire process flow, estimate execution costs, and debug issues by examining specific workflow stages. However, this predictability comes at the cost of flexibility when handling edge cases or novel scenarios that don't fit the predefined workflow structure.

When to use: Use sequential workflows when tasks can be cleanly decomposed into fixed subtasks. The main goal is to trade off latency for higher accuracy by making each AI call an easier, more focused task.

Consider sequential orchestration in these scenarios: multi-stage processes with clear linear dependencies and predictable workflow progression, data transformation pipelines where each stage adds specific value that the next stage depends on, workflow stages that can't be parallelized, and progressive refinement requirements like draft-review-polish workflows.

Use sequential patterns when you understand the availability and performance characteristics of every agent in the pipeline, and where failures or delays in one agent's processing are tolerable for the overall task completion.

Examples where sequential workflows prove effective include generating marketing copy then translating it into different languages, writing a document outline, validating that outline meets specific criteria, then writing the full document based on the approved outline (opens in new tab).

When to avoid: Avoid sequential workflows for processes that include only a few stages that a single agent can accomplish effectively, when agents need to collaborate rather than hand off work, or when the workflow requires backtracking or iteration.

Example: Multi-agent sequential workflow - automated data science insights

A company deploys a multi-agent workflow solution to automate their data analysis requests, enabling rapid insights generation without bottlenecking the data science team.

1. Analysis request: A stakeholder submits a data analysis request through the system (e.g., "Analyze Q4 sales performance by region" or "Identify customer churn risk factors").

2. Scoping agent: The scoping agent analyzes the incoming request, determines the analysis type (descriptive, diagnostic, predictive, or prescriptive), identifies required data sources and methodologies, assesses complexity level, and routes to the appropriate analytical pathway.

3. Data engineering agent: The data engineering agent uses the scoping output to extract data from relevant sources (data warehouses, APIs, databases), performs data cleaning and validation, handles missing values and outliers, engineers relevant features, and prepares analysis-ready datasets.

4. Analysis agent: The analysis agent takes the prepared data and executes the appropriate analytical workflow—running statistical tests, building models, generating visualizations, identifying key patterns and insights—or flags complex requests requiring human data scientist intervention with a detailed handoff package.

5. Review/escalation: The analysis results are either automatically validated and approved for distribution or queued for review by a senior data scientist for quality assurance and interpretation refinement.

6. Deliver insights: The final analysis outputs (reports, dashboards, model predictions, or recommendations) are packaged and delivered to stakeholders through their preferred channels.

Parallel workflows

Parallel workflows distribute independent tasks across multiple agents simultaneously, with results merged or processed concurrently. This pattern excels when tasks require diverse perspectives or specializations, enabling significant speed improvements through concurrent processing.

The concurrent orchestration pattern runs multiple agents simultaneously on the same task, allowing each agent to provide independent analysis from its unique perspective or specialization. This resembles the fan-out/fan-in (opens in new tab) cloud design pattern, where results are often aggregated but not required to be.

This pattern addresses scenarios requiring diverse insights or approaches to the same problem. Instead of sequential processing, all agents work in parallel, reducing overall runtime and providing comprehensive problem space coverage. Each agent can independently produce results within the workload, such as invoking tools or updating different data stores.

Agents operate independently without handing off results to each other, though an agent might invoke additional agents using its own orchestration approach. The pattern supports both deterministic calls to all registered agents and dynamic selection based on task requirements.

When to use: Use parallelization when divided subtasks can be processed simultaneously for speed, or when multiple perspectives are needed for higher confidence results. For complex tasks with multiple considerations, AI models generally perform better when each consideration is handled by a separate call, allowing focused attention on each specific aspect.

Examples where parallelization proves useful include sectioning approaches like implementing guardrails where one model processes user queries while another screens for inappropriate content, or automating evaluations where each call evaluates different aspects of model performance. Voting patterns work well for reviewing code vulnerabilities with several different prompts, or evaluating content appropriateness with multiple prompts (opens in new tab) using different vote thresholds to balance false positives and negatives.

When to avoid: Avoid parallel workflows when agents need to build on each other's work or require cumulative context in a specific sequence, when the task requires a specific order of operations or deterministic results from running in a defined sequence, or when resource constraints like model quotas make parallel processing inefficient. Don't use parallel patterns when agents can't reliably coordinate changes to shared state or external systems while running simultaneously, when there's no clear conflict resolution strategy to handle contradictory results from each agent, or when result aggregation logic is too complex or lowers the quality of the results.

Example: Multi-agent parallel workflow - financial risk assessment

A financial institution deploys a multi-agent parallel workflow to evaluate loan applications and investment opportunities, enabling faster decision-making while maintaining comprehensive risk analysis across critical dimensions.

1. Risk assessment request: A loan application or investment proposal is submitted to the system for comprehensive risk evaluation.

2. Data aggregation agent: The data aggregation agent collects all relevant information including credit reports, financial statements, market data, regulatory filings, and historical performance metrics from internal and external data sources.

3. Parallel agents (leveraging their own tools)

  • 3a. Credit risk agent: Simultaneously analyzes borrower creditworthiness, debt-to-income ratios, payment history, and collateral quality to generate credit risk scores and probability of default calculations.
  • 3b. Market risk agent: Concurrently evaluates market volatility, interest rate sensitivity, sector exposure, and economic indicators to assess potential losses from market movements and economic downturns.
  • 3c. Operational risk agent: In parallel, examines internal process risks, fraud indicators, compliance gaps, and operational capacity to handle the transaction, identifying potential operational failures or irregularities.
  • 3d. Regulatory compliance agent: Simultaneously reviews regulatory requirements, anti-money laundering checks, know-your-customer compliance, and jurisdictional restrictions to ensure full regulatory adherence.

4. Risk aggregation and decision engine: All parallel risk assessments are consolidated, weighted according to institutional policies, and synthesized into comprehensive risk profiles with actionable recommendations.

5. Submit risk assessment results: The final multi-agent risk evaluation with approval/denial recommendations, risk scores, and detailed analysis reports is delivered to decision makers.

Evaluator-optimizer

Evaluator-optimizer (opens in new tab) workflows use two AI systems in iterative cycles, one generates content while another evaluates and provides feedback, repeating until quality standards are met. This pattern delivers significant improvements when properly implemented, though it comes with higher token costs.

The pattern operates through structured feedback loops where a generator creates initial responses and incorporates feedback for successive improvements, while an evaluator assesses content against predefined criteria (opens in new tab) and provides actionable guidance. This resembles writer-editor collaboration, with specific suggestions incorporated in revised drafts.

When to use: Use evaluator-optimizer workflows when clear evaluation criteria exist and iterative refinement provides demonstrable value through AI feedback loops. This pattern excels for content creation requiring nuance like literary translation, code generation with security requirements, professional communications where tone matters, and research tasks needing multi-step reasoning with validation.

When to avoid: Avoid evaluator-optimizer workflows when first-attempt quality already meets requirements, evaluation criteria are subjective or unclear, or when time and cost constraints outweigh quality improvements. Don't use this pattern for real-time applications requiring immediate responses, simple routine tasks like basic classification, or resource-constrained environments with strict token budgets. Avoid when deterministic solutions exist, when evaluator workflows lack domain expertise for meaningful feedback, or when performance degradation outweigh benefits.

Example: Multi-agent evaluator workflow - API documentation creator

A software development organization deploys an evaluator-optimizer workflow to automatically generate comprehensive API documentation from codebases, ensuring technical accuracy and developer usability through iterative refinement cycles that eliminate manual documentation bottlenecks.

1. Code input: Development team submits API codebase to the documentation generation system.

2. Generator agent: Analyzes codebase and creates initial documentation including endpoint descriptions, parameters, examples, and authentication requirements.

3. Technical evaluator agent: Validates documentation accuracy against actual code implementation, checking parameter types, endpoint coverage, and example correctness.

4. Refinement cycle: Generator incorporates feedback from both evaluators and iteratively improves documentation until all criteria are met.

5. Published documentation: Final polished API documentation is automatically published to the developer portal with interactive examples and comprehensive reference materials.

This process typically runs 2-4 cycles, significantly improving documentation quality while maintaining technical accuracy.

Emerging patterns

As organizations push the boundaries of what's possible with AI agents, several experimental patterns are moving from research labs into early-stage implementations. In the following section, we highlight some of these emerging patterns.

Agent pattern: Dynamic agent generation

Dynamic agent generation represents a burgeoning experimental approach that takes modularity to its logical conclusion: agents created at runtime by assembling components from libraries of prompts, tools, and configurations, then dissolved after task completion. While no production systems currently implement true dynamic creation, the technical foundations exist across multiple research projects and experimental frameworks like AutoGen (opens in new tab) or Semantic Kernel (opens in new tab).

This pattern offers compelling advantages for resource optimization and task-specific performance; rather than maintaining pre-configured agents, systems can analyze incoming requests and automatically instantiate agents with precisely the required capabilities, then free those resources when tasks complete. However, significant challenges remain around context management complexity, emergent behavior risks, and the overhead costs of dynamic creation. Current research into multi-agent coordination and event-driven architectures provides the groundwork, but organizations should approach this as experimental territory.

Architecture pattern: Network/peer-to-peer systems

Network architectures represent significant evolution in multi-agent coordination, eliminating hierarchical bottlenecks through "many-to-many agent communication where any agent can communicate with any other agent directly". Early benchmarking shows "swarm architecture slightly outperforms supervisor architecture across the board" because agents can collaborate directly without supervisory translation layers.

Decision framework: Which pattern for which use case

Understanding architecture patterns is only the first step. The critical challenge for engineering leaders is selecting the right approach for your specific constraints: budget, timeline, complexity, and risk tolerance. Rather than choosing based on technical sophistication, successful implementations match architectural complexity to business value through systematic evaluation of three key dimensions.

The three critical questions

Before diving into specific patterns, every enterprise team needs to answer these fundamental questions:

1. What level of control do you need?

High control requirements (regulatory compliance, financial transactions, safety-critical operations) → Start with single agents or sequential workflows

Think about it this way: if you need to explain exactly why the system made a specific decision to auditors, regulators, or executives, you want predictable, traceable behavior. A single agent handling loan approvals with clear decision criteria is far easier to audit than a multi-agent system where three different AI models collaborated on the recommendation.

Moderate control requirements (customer support, content creation, data analysis) → Consider hierarchical multi-agent systems

For scenarios where you need flexibility but still want oversight, hierarchical systems give you the best of both worlds. A supervisor agent can enforce business rules while specialist agents handle the complexity.

Low control requirements (research, brainstorming, complex analysis) → Collaborative multi-agent systems become viable

When the goal is exploring possibilities or handling truly complex problems, the unpredictability of collaborative agents becomes a feature, not a bug.

2. How complex is your problem domain?

Single domain problems (answering product questions, processing returns, generating reports) → Single agents handle these efficiently

Don't over-engineer. If the work involves straightforward, repeatable tasks, a single well-designed agent is likely sufficient.

Multi-domain but predictable problems (employee onboarding, compliance workflows, standard analysis tasks) → Sequential or parallel workflows

When you can map out the process steps but need different expertise at each stage, workflows provide structure without excessive complexity.

Complex, open-ended problems (strategic analysis, research projects, system troubleshooting) → Multi-agent architectures

These problems require breaking down into smaller parts and different approaches. If the work benefits from multiple perspectives or specialized Skills (opens in new tab), multi-agent systems may make sense.

3. What are your resource constraints?

Limited budget/tokens → Single agents or carefully designed parallel workflows

Multi-agent systems use roughly 10-15x more tokens than single agents. Do the math on your expected volume before committing to complex architectures.

Time-to-market pressure → Start with single agents, plan an evolution path

You can deploy a single agent in weeks. Multi-agent systems take months to get right. Build something that works, then enhance it.

Long-term strategic initiative → Design for modular evolution

If this is a multi-year initiative, build your first single agent with interfaces that support adding more agents later. Design for evolution from the beginning: maintain consistent user experiences while building capability for backend architectural changes as requirements grow.

4. Do you need deep domain expertise?

Single domain with established workflows → Single agent with specialized Skills

Before jumping to multi-agent architectures, consider whether a single agent equipped with domain-specific skills can solve your problem. Skills provide deep expertise without the complexity of multi-agent coordination.

Multiple distinct domains requiring coordination → Multi-agent systems with specialized Skills

When domains must work together (e.g., legal review coordinating with financial analysis), multi-agent systems where each agent has appropriate Skills provide both specialization and coordination.

Example: A contract review system might start with a single agent using legal skills. As complexity grows, it could evolve into a multi-agent system where separate agents handle contract analysis, risk assessment, and compliance checking—each with their own specialized Skills.

Pattern selection guide

These constraints translate into clear architectural recommendations:

Single agents work best for

  • Customer service processes for well-defined product categories
  • Document processing with clear business rules
  • Code review and basic development tasks
  • Routine analysis and reporting

Sequential workflows work best for

  • Multi-step approval processes
  • Content creation pipelines (draft → review → publish)
  • Data transformation and validation
  • Compliance checking with multiple criteria

Parallel workflows work best for

  • Multiple perspectives improve quality
  • Independent analyses can run simultaneously
  • Speed matters more than coordination overhead
  • Risk assessment requires diverse viewpoints

Multi-Agent systems work best for

  • Complex problem-solving requiring diverse expertise
  • Research and analysis projects
  • Dynamic customer interactions spanning multiple systems
  • Strategic planning and decision support

Real-world evolution: An e-commerce platform's journey

  • Phase 1: Single agent for customer inquiries (proving value)
  • Phase 2: Routing pattern separating order status, product questions, complaints
  • Phase 3: Specialized agents for each category with shared context
  • Phase 4: Multi-agent system with inventory, payment, and shipping coordination
  • Phase 5: Evaluator agents for quality assurance and continuous improvement

The key: your architecture should evolve with your needs. Start simple, measure everything, add complexity only when it delivers measurable value. The best architecture is the simplest one meeting today's requirements while providing a path to tomorrow's capabilities.

Hybrid architecture strategies

The decision framework provides clear starting points, but production systems often evolve into hybrid architectures that combine multiple patterns strategically. Understanding these combinations prevents architectural dead ends and enables systematic scaling.

Common hybrid patterns

Hierarchical systems with parallel processing

  • A supervisor agent delegates to specialist agents; the specialist agents coordinate parallel workflows. For example, a financial risk assessment supervisor might delegate to credit, market, and operational risk agents, each running parallel analyses within their domain.

Sequential workflows with dynamic routing

  • Linear processes that invoke different agent types based on intermediate results. A customer service workflow might start with classification, then route to either a simple resolution agent or a complex multi-agent research team based on issue complexity.

Single agents with multi-agent escalation

  • Simple agents handle routine tasks but automatically trigger sophisticated multi-agent systems when encountering edge cases. This optimizes costs while maintaining capability for complex scenarios.

Remember, you are not bound by the simple architecture patterns. When your business needs justify the added complexity, combining patterns strategically can unlock capabilities that single approaches cannot achieve.