Chapter 02

Common use cases and applications for AI agents

Chapter 02
57 min remaining

To understand where agents deliver real business value, let's examine how organizations are deploying them today. Real-world implementations reveal patterns that can guide your own strategic decisions and help you identify the highest-impact opportunities within your organization.

Coding

Accelerated development on enterprise systems: Augment Code (opens in new tab) uses Claude on Google Cloud's Vertex AI to help developers navigate complex codebases with millions of interdependent lines of code. One enterprise customer completed a project in 2 weeks that their CTO estimated would take 4-8 months, while developer onboarding accelerated from weeks to 1-2 days. The platform helps teams understand sophisticated software systems faster, enabling them to write, document, and maintain code more efficiently.

Data analysis

Conversational observability data exploration: Grafana uses Claude to power an intelligent assistant that enables teams at all skill levels, from CTOs to junior engineers, to unlock observability data through natural language (opens in new tab). Users can ask questions like "What's the request latency for my checkout service?" and Claude automatically finds relevant metrics and constructs appropriate PromQL and LogQL queries.

Customer support and operations

High-resolution automated support at scale: Intercom's Fin AI agent, powered by Claude, achieves up to 86% resolution rates (opens in new tab) with human-quality responses across over 25,000 customers. The platform delivers a 51% average resolution rate out of the box (before customization), reduces response times from 30 minutes to seconds, and supports over 45 languages.

AI-enhanced human support coordination: Assembled uses Claude to power their Assist platform, achieving a 20% increase in customer satisfaction (opens in new tab) while decreasing support spend, over 50% reduction in escalations, and more than 30% improvement in cases solved per hour. Their approach focuses on resolving complex Tier 2+ issues rather than just deflecting simple queries.

Enterprise legal knowledge at scale: Thomson Reuters uses Claude in Amazon Bedrock to power CoCounsel, delivering expertise from 3,000+ subject matter experts (opens in new tab) and over 150 years of authoritative content to legal and tax professionals. The platform processes complex contracts and tax documents with rigorous accuracy through expert validation, with customers reporting they "can easily see it cutting the time in half, maybe even more" and describing CoCounsel's efficiency as "staggering" - freeing professionals to "focus on higher-level, more strategic work."

Flexible legal AI with superior instruction-following: Legora uses Claude to power their entire legal platform, achieving 18% higher performance (opens in new tab) on their proprietary large legal evaluation set across complex tasks. Claude Sonnet's gains come from "consistency over large tasks and documents and accurately following complex instructions," enabling Legora to build flexible agentic workflows that adapt to different practice areas and client requirements, helping lawyers "review and research with precision, draft smarter, and collaborate seamlessly."

Marketing

Automated multi-platform advertising at scale: Advolve uses Claude to orchestrate their entire digital customer acquisition process, managing millions of ads simultaneously across platforms with real-time data validation and dynamic budget allocation. The system achieves a 90% reduction in operational work time and a 15% increase in customer return on ad spend (ROAS), with their platform reaching "human-level ROAS when managing multi-million dollar budgets in under 30 days" for major enterprise clients managing ad budgets exceeding $100M.

Vertical spotlight: Financial services

Automated fraud detection and risk assessment: Inscribe uses Claude to power AI Risk Agents that reduce fraud review time by 20x—from 30 minutes to 90 seconds—while increasing output by 70x (opens in new tab) in client examples. The AI Fraud Analyst detects fraud in images and PDFs, verifies applicant details through KYC and KYB checks, uncovers risky transactions, and provides auditable risk reports in approximately 90 seconds. This enables financial institutions to expand access to creditworthy but underserved populations including thin-file, unbanked, and credit-invisible individuals.