Chapter 01

Executive summary

Chapter 01
63 min remaining

Generative AI answers questions. AI agents solve problems

For companies across industries, agents offer the potential for scaling operations in ways current automation could never deliver: open-ended problem-solving, dynamic decision-making, and complex multistep processes where the path forward isn't predetermined.

Organizations are seeing significant results from autonomous agents in production. For example, Coinbase (opens in new tab), the leading cryptocurrency exchange managing $226 billion in quarterly trading volume, built agentic customer support systems powered by Claude. Their Claude-powered agents handle thousands of messages per hour while maintaining 99.99% availability—critical when customers need constant access to their funds. The platform has spawned 35-50 internal AI applications, transforming how the company serves millions of users globally.

Tines (opens in new tab), the workflow orchestration and automation platform for security and IT teams, built agentic workflow systems with Claude. Their agents dynamically handle workflow logic during execution, collapsing complex multi-step security operations into single-agent operations, corresponding to 100x time-to-value improvement.

And Gradient Labs (opens in new tab), the company building customer operations agents for financial services, deployed a customer support agent with Claude that understands customer queries within context and executes standard operating procedures. Achieving 80-90% resolution rates, their agents can handle complex workloads with limited human intervention, enabling employees to focus on relationship building and other strategic work.

AI agents open up countless possibilities for organizations of every size and sector, but implementing them requires careful consideration of architecture patterns, cost management, and operational governance.

The business case for AI agents

Think of an AI agent (opens in new tab) as a smart digital assistant that can work independently to solve complex business problems by using tools that connect to your real systems. At its core, an AI agent represents a sophisticated evolution of large language models that can autonomously direct their own processes and tool usage (opens in new tab) to accomplish complex tasks.

Traditional automation requires rigid prewritten scripts with every step mapped in advance. Agents work differently. They assess a task, choose appropriate tools, try approaches, evaluate results, and adjust strategies as needed, much like a skilled employee tackles unfamiliar projects. For example, an agent handling customer support escalations could read the issue, check account history, consult knowledge bases, draft personalized responses, and loop in specialists, all without human intervention.

What makes these systems powerful is their capacity for autonomous reasoning and tool selection (opens in new tab), combined with the ability to recover from errors and maintain persistence toward goal completion. Unlike traditional workflows where predefined code paths orchestrate AI interactions, agents maintain dynamic control over their decision-making processes, adapting based on environmental feedback and intermediate results.

This makes them particularly valuable for scaling complex operations where exact steps can't be predetermined, such as incident response, data analysis, customer onboarding flows, or development workflows where automated testing creates feedback loops for iterative problem-solving.

What organizations are achieving

The organizations deploying agents are seeing numbers that matter.

At a retail bank, for example, AI agents transformed credit risk memo creation. What used to take relationship managers weeks of manually reviewing ten different data sources now delivers 20 to 60 percent productivity gains (opens in new tab) and cuts credit turnaround time by 30 percent. A European equipment manufacturer with over €10 billion in revenue mapped out their agentic AI strategy and found

  • from teams running these systems in production
  • Architecture patterns from single agents to multi-agent orchestration, with clear guidance on matching your specific problem to the right pattern(s)
  • Technical requirements including API capabilities, tool integration, and memory management for production-ready agents that actually work at scale
  • Security and compliance frameworks for protecting sensitive data while managing the unique risks that come with autonomous systems
  • Implementation strategies for building teams and infrastructure that scale with model improvements (instead of fighting against them)
  • Future-readiness indicators to help you build systems that grow more powerful as the underlying models improve – without growing more complex

Let's dive in.